Loading

Configuration and multi-file skills

Lesson 310 min
In this lessonBy the end, you’ll be able to
  • Configure advanced skill metadata fields including allowed-tools and model
  • Write effective skill descriptions that reliably trigger on the right requests
  • Use allowed-tools to pre-approve the tools a skill needs without limiting Claude to them
  • Organize complex skills using progressive disclosure and multi-file structures

Configuration and multi-file skills

Loading

Configuration and multi-file skills · 4 min

SummaryTranscript

This video covers the advanced techniques that make skills more powerful: the full set of metadata fields, how to write descriptions that trigger reliably, pre-approving the tools a skill needs, and organizing larger skills across multiple files using progressive disclosure. You'll learn how to keep your skills efficient while still supporting complex use cases.

Key takeaways

  • name and description are required — allowed-tools and model are optional but powerful additions
  • A good description answers two questions: What does the skill do? When should Claude use it?
  • allowed-tools pre-approves the listed tools while the skill is active, so Claude can use them without asking, and it doesn't limit Claude to those tools
  • Progressive disclosure: keep SKILL.md under 500 lines and link to supporting files (references, scripts, assets) that Claude reads only when needed
  • Scripts execute without loading their contents into context — only the output consumes tokens, keeping context efficient

A basic skill works with just a name and description, but there are several advanced techniques that can make your skills much more effective in Claude Code. Let's walk through the key fields, best practices for descriptions, tool permissions, and how to structure larger skills.

Skill Metadata Fields

The agent skills open standard defines the core fields in the SKILL.md frontmatter, and Claude Code adds a few of its own, such as model. Two are required, and the rest are optional:

  • name (required) — Identifies your skill. Use lowercase letters, numbers, and hyphens only. Maximum 64 characters. Should match your directory name.
  • description (required) — Tells Claude when to use the skill. Maximum 1,024 characters. This is the most important field because Claude uses it for matching.
  • allowed-tools (optional) — Pre-approves the listed tools, so Claude can use them without asking permission while the skill is active.
  • model (optional) — Specifies which Claude model to use for the skill.

Writing Effective Descriptions

Be explicit with your instructions. If someone told you "your job is to help with docs," you wouldn't know what to do — and Claude thinks the same way.

A good description answers two questions:

  1. What does the skill do?
  2. When should Claude use it?

If your skill isn't triggering when you expect it to, try adding more keywords that match how you actually phrase your requests. The description is what Claude uses to decide whether a skill is relevant, so the language matters.

Pre-approving tools with allowed-tools

Sometimes a skill relies on the same handful of tools every time it runs, and you don't want to approve each call by hand. The allowed-tools field pre-approves the tools you list, so Claude can use them without a permission prompt for the rest of the turn that invoked the skill. The grant clears when you send your next message.

In this example, the allowed-tools field is set to Read, Grep, Glob, Bash. When this skill is active, Claude can use those four tools without asking permission. It doesn't lose access to anything else: if the skill's instructions lead Claude to edit or write a file, that goes through your normal permission settings like any other tool call. One caution: listing Bash on its own pre-approves shell commands in general, so reserve that for skills you trust, or narrow it to a pattern such as Bash(git status *).

yaml
---
name: codebase-onboarding
description: Helps new developers understand the system works.
allowed-tools: Read, Grep, Glob, Bash
model: sonnet
---

If you omit allowed-tools entirely, nothing is pre-approved and Claude uses its normal permission model for every tool. To go the other way and take tools away while a skill is active, use a separate Claude Code frontmatter field, disallowed-tools, which removes the tools you list from the set Claude can use.

Progressive Disclosure

Skills share Claude's context window with your conversation. When Claude activates a skill, it loads the contents of that SKILL.md into context. But sometimes you need references, examples, or utility scripts that the skill depends on.

Cramming everything into one 2,000-line file has two problems: it takes up a lot of context window space, and it's not fun to maintain.

Progressive disclosure solves this. Keep essential instructions in SKILL.md and put detailed reference material in separate files that Claude reads only when needed.

The open standard suggests organizing your skill directory with:

  • scripts/ — Executable code
  • references/ — Additional documentation
  • assets/ — Images, templates, or other data files

Then in SKILL.md, link to the supporting files with clear instructions about when to load them:

In this example, Claude reads architecture-guide.md only when someone asks about system design. If they're asking where to add a component, it never loads that file. It's like having a table of contents in the context window rather than the entire document.

A good rule of thumb: keep SKILL.md under 500 lines. If you're exceeding that, consider whether the content should be split into separate reference files.

Using Scripts Efficiently

Scripts in your skill directory can run without loading their contents into context. The script executes and only the output consumes tokens. The key instruction to include in your SKILL.md is to tell Claude to run the script, not read it.

This is particularly useful for:

  • Environment validation
  • Data transformations that need to be consistent
  • Operations that are more reliable as tested code than generated code

Lesson reflection

  • Think about a skill you'd like to build that involves multiple files. How would you structure the SKILL.md versus supporting reference files?
  • For a skill your team shares, which tools would you pre-approve with allowed-tools, and which would you rather Claude keep asking about?

What's next

In the next lesson, we'll compare skills to the other ways you can customize Claude Code — CLAUDE.md, subagents, hooks, and MCP servers — so you can choose the right tool for each situation.