Loading
In this lessonBy the end, you’ll be able to
  • Share skills with your team by committing them to a Git repository
  • Distribute skills across projects through plugins and marketplaces
  • Deploy skills organization-wide using enterprise managed settings
  • Configure custom subagents to use specific skills

Sharing skills

Loading

Sharing skills · 4 min

SummaryTranscript

Skills become much more valuable when they're shared across a team or organization. This video covers the three main distribution methods — repository commits, plugins, and enterprise managed settings — and explains how to configure custom subagents to use skills. You'll learn which approach fits which scenario and how to handle an important gotcha: subagents don't inherit skills automatically.

Key takeaways

  • Project skills in .claude/skills are shared automatically through Git — anyone who clones the repo gets them
  • Plugins let you distribute skills across repositories via marketplaces for broader community use
  • Enterprise managed settings deploy skills organization-wide with the highest priority, ideal for mandatory standards and compliance
  • Subagents don't see the skills you've already invoked. If they have the Skill tool, they can still find and invoke skills
  • Built-in agents (like Explore and Plan) don't preload skills. Only custom subagents can list skills to load at startup, in their skills field

Skills become much more valuable when they're shared. A PR review skill that only you use is helpful, but that same skill shared across your entire team standardizes code review and creates a consistent experience across your organization. Let's look at the different ways you can distribute skills.

Committing Skills to Your Repository

The simplest sharing method is committing skills directly to your repository. Place them in .claude/skills, and anyone who clones the repo gets those skills automatically — no extra installation needed.

When you push updates, everyone gets them on the next pull. This approach works well for:

  • Team coding standards
  • Project-specific workflows
  • Skills that reference your codebase structure

The .claude directory contains your agents, hooks, skills, and settings — all version-controlled and shared with the team through normal Git workflows.

Distributing Skills Through Plugins

Plugins are a way to extend Claude Code with custom functionality designed to be shared across teams and projects. In your plugin project, create a skills directory that follows a similar file structure to the .claude directory — each skill gets its own folder with a SKILL.md file inside.

After you distribute your plugin to a marketplace, other users can discover and install it into Claude Code for themselves.

Claude Code Discover plugins, a searchable list of plugins from claude-plugins-official with install counts.

This approach is best when your skills aren't too project-specific and can be useful to community members beyond your immediate team.

Enterprise Deployment Through Managed Settings

Administrators can deploy skills organization-wide through managed settings. Each skill goes in .claude/skills/ inside the managed settings directory on each machine, for example, /etc/claude-code/.claude/skills/ on Linux. Enterprise skills take the highest priority: they override personal and project skills with the same name.

managed-settings.json with telemetry environment variables, two company announcements, and a strictKnownMarketplaces list.

Managed settings also control plugins. For example, strictKnownMarketplaces limits which marketplaces people can add and install plugins from. The screenshot above includes an npm entry, which matches nothing, so this example uses a url entry instead:

json
"strictKnownMarketplaces": [
  {
    "source": "github",
    "repo": "acme-corp/approved-plugins"
  },
  {
    "source": "url",
    "url": "https://plugins.example.com/marketplace.json"
  }
]

Enterprise deployment is the right choice for mandatory standards, security requirements, compliance workflows, and coding practices that must be consistent across the organization. The keyword here is "must."

Skills and Subagents

Here's something that surprises people: a subagent doesn't see the skills you've already invoked. When you delegate a task to a subagent, it starts with a fresh, clean context, unless it's a fork, which starts with a copy of your conversation. A subagent that starts fresh can still find and invoke skills through the Skill tool, as long as it has that tool.

There are important distinctions to understand:

  • Built-in agents (like Explore and Plan) don't preload skills
  • Custom subagents you define can preload the skills you list in their skills field. If you give one a tools list, keep Skill in it so the subagent can still invoke unlisted skills
  • Preloaded skills are loaded in full when the subagent starts, not on demand like in the main conversation

To create a custom subagent with skills, add an agent markdown file in .claude/agents. You can write the file yourself or ask Claude to create it for you. If .claude/agents didn't exist when your session started, restart Claude Code to load the new subagent. The screenshot below shows the /agents wizard, which was removed in Claude Code v2.1.198.

Claude Code new agent prompt, typed text starting "I want you to review the frontend for any issues with accessibility".

The agent file's skills field lists which skills to load. Here's what the frontmatter looks like:

yaml
---
name: frontend-security-accessibility-reviewer
description: "Use this agent when you need to review frontend code for accessibility..."
tools: Bash, Glob, Grep, Read, WebFetch, WebSearch, Skill
model: sonnet
color: blue
skills: accessibility-audit, performance-check
---

When you delegate to this subagent, it has both skills loaded and applies them to every review. First make sure the skills exist in your .claude/skills directory, then either create a new subagent or add the skills field to an existing agent's markdown file.

This pattern works really well when:

  • You want isolated task delegation with specific expertise
  • Different subagents need different skills (frontend reviewer vs. backend reviewer)
  • You want to enforce standards in delegated work without relying on prompts

Lesson reflection

  • Which sharing method (repository, plugin, enterprise) makes the most sense for the skills you've been thinking about building?
  • Do you have workflows where custom subagents with specific skills would improve consistency in delegated work?

What's next

In the final lesson, you'll learn how to troubleshoot common skill issues — from skills that don't trigger, to priority conflicts, to runtime errors — with a practical checklist you can reference anytime.