Loading

Skills vs. other Claude Code features

Lesson 46 min
In this lessonBy the end, you’ll be able to
  • Compare skills to CLAUDE.md, subagents, hooks, and MCP servers
  • Choose the right Claude Code customization feature for a given use case
  • Design a complementary setup that combines multiple features effectively

Skills vs. other Claude Code features

Loading

Skills vs. other Claude Code features · 3 min

SummaryTranscript

Claude Code offers several customization options, and choosing the wrong one can lead to unnecessary complexity. This video breaks down when to use skills versus CLAUDE.md, subagents, hooks, and MCP servers. You'll learn the key differences between each option and how they complement each other in a typical development setup.

Key takeaways

  • CLAUDE.md loads into every conversation and is best for always-on project standards. Skills load on demand and are best for task-specific expertise
  • Subagents run in isolated execution contexts — use them for delegated work. Skills add knowledge to your current conversation
  • Hooks are event-driven (fire on file saves, tool calls). Skills are request-driven (activate based on what you're asking)
  • MCP servers provide external tools and integrations — a different category entirely from skills
  • Each feature handles its own specialty — combine them rather than forcing everything into one approach

Claude Code offers several customization options: Skills, CLAUDE.md, subagents, hooks, and MCP servers. They solve different problems, and knowing when to use each prevents you from building the wrong thing. Let's break them down.

CLAUDE.md vs Skills

CLAUDE.md loads into every conversation, always. If you want Claude to use TypeScript strict mode in your project, put it in your CLAUDE.md file.

Skills load on demand. When Claude matches a request to a skill, that skill's instructions join the conversation. Your PR review checklist doesn't need to be in context when you're writing new code — it activates when you ask for a review.

Use CLAUDE.md for:

  • Project-wide standards that always apply
  • Constraints like "never modify the database schema"
  • Framework preferences and coding style

Use Skills for:

  • Task-specific expertise
  • Knowledge that's only relevant sometimes
  • Detailed procedures that would clutter every conversation

Skills vs Subagents

Skills add knowledge to your current conversation. When a skill activates, its instructions join the existing context.

Subagents run in a separate context. They receive a task, work on it independently, and return results. They're isolated from the main conversation.

Use Subagents when:

  • You want to delegate a task to a separate execution context
  • You need different tool access than the main conversation
  • You want isolation between delegated work and your main context

Use Skills when:

  • You want to enhance Claude's knowledge for the current task
  • The expertise applies throughout a conversation

Skills vs Hooks

Hooks fire on events. A hook might run a linter every time Claude saves a file, or validate input before certain tool calls. They're event-driven.

Skills are request-driven. They activate based on what you're asking.

Use Hooks for:

  • Operations that should run on every file save
  • Validation before specific tool calls
  • Automated side effects of Claude's actions

Use Skills for:

  • Knowledge that informs how Claude handles requests
  • Guidelines that affect Claude's reasoning

Putting It All Together

A typical setup might include:

  • CLAUDE.md — always-on project standards
  • Skills — task-specific expertise that loads on demand
  • Hooks — automated operations triggered by events
  • Subagents — isolated execution contexts for delegated work
  • MCP servers — external tools and integrations

Each handles its own specialty. Don't force everything into skills when another option fits better — and you can use multiple at a time. Skills provide automatic task-specific expertise, CLAUDE.md is for always-on instructions, subagents run in isolated contexts, hooks fire on events, and MCP provides external tools.

Use skills when you have knowledge that Claude should apply automatically when the topic is relevant, and combine them with other features for comprehensive customization.

Lesson reflection

  • Look at your current CLAUDE.md file. Is there anything in it that would work better as a skill (loaded only when relevant)?
  • Think about your team's development workflow. Which combination of Claude Code features (skills, hooks, subagents, MCP) would address your most common pain points?

What's next

In the next lesson, you'll learn how to share skills with your team and organization — from committing them to repositories, to distributing via plugins, to enterprise-wide deployment through managed settings.