Loading
In this lessonBy the end, you’ll be able to
  • Define what Claude Code skills are and how they work
  • Explain where skills live (personal vs. project directories)
  • Distinguish between skills, CLAUDE.md, and slash commands
  • Identify scenarios where skills are the right customization tool

What are skills?

Loading

What are skills? · 3 min

SummaryTranscript

This video introduces skills — reusable markdown files that teach Claude Code how to handle specific tasks automatically. Instead of repeating instructions every time you ask Claude to review a PR or write a commit message, you write a skill once and Claude applies it whenever the task comes up. The video covers what skills are, where they live, and how they compare to other Claude Code customization options.

Key takeaways

  • Skills are folders of instructions that Claude Code can discover and use to handle tasks more accurately. Each skill lives in a SKILL.md file with a name and description in its frontmatter
  • Claude uses the description to match skills to requests. When you ask Claude to do something, it compares your request against available skill descriptions and activates the ones that match
  • Personal skills go in ~/.claude/skills and follow you across all projects. Project skills go in .claude/skills inside a repository and are shared with anyone who clones it
  • Skills load on demand — unlike CLAUDE.md (which loads into every conversation) or slash commands (which require explicit invocation), skills activate automatically when Claude recognizes the situation
  • If you find yourself explaining the same thing to Claude repeatedly, that's a skill waiting to be written

Every time you explain your team's coding standards to Claude, you're repeating yourself. Every PR review, you re-describe how you want feedback structured. Every commit message, you remind Claude of your preferred format. Skills fix this.

A skill is a markdown file that teaches Claude how to do something once. Claude then applies that knowledge automatically whenever it's relevant.

What Skills Are

Skills are folders of instructions and resources that Claude Code can discover and use to handle tasks more accurately. Each skill lives in a SKILL.md file with a name and description in its frontmatter.

The description is how Claude decides whether to use the skill. When you ask Claude to review a PR, it matches your request against available skill descriptions and finds the relevant one. Claude reads your request, compares it to all available skill descriptions, and activates the ones that match.

Here's what a skill's frontmatter looks like:

yaml
---
name: pr-review
description: Reviews pull requests for code quality. Use when reviewing PRs or checking code changes.
---

Below the frontmatter, you write the actual instructions — your review checklist, formatting preferences, or whatever Claude needs to know for that task.

Where Skills Live

You can store skills in different places depending on who needs them:

  • Personal skills go in ~/.claude/skills (your home directory). These follow you across all your projects — your commit message style, your documentation format, how you like code explained.
  • Project skills go in .claude/skills inside the root directory of your repository. Anyone who clones the repo gets these skills automatically. This is where team standards live, like your company's brand guidelines, preferred fonts, and colors for web design.

On Windows, personal skills live in C:/Users/<your-user>/.claude/skills.

Project skills get committed to version control alongside your code, so the whole team shares them.

Skills vs. CLAUDE.md vs. Slash Commands

Claude Code has several ways to customize behavior. Skills are unique because they're automatic and task-specific. Here's how they compare:

  • CLAUDE.md files load into every conversation. If you want Claude to always use TypeScript's strict mode, that goes in CLAUDE.md.
  • Skills load on demand when they match your request. Claude only loads the name and description initially, so they don't fill up your entire context window. Your PR review checklist doesn't need to be in context when you're debugging — it loads when you actually ask for a review.
  • Slash commands require you to explicitly type them. Skills don't. Claude applies them when it recognizes the situation.

When Claude matches a skill to your request, you'll see it load in the terminal:

When to Use Skills

Skills work best for specialized knowledge that applies to specific tasks:

  • Code review standards your team follows
  • Commit message formats you prefer
  • Brand guidelines for your organization
  • Documentation templates for specific types of docs
  • Debugging checklists for particular frameworks

The rule of thumb is simple: if you find yourself explaining the same thing to Claude repeatedly, that's a skill waiting to be written.

Lesson reflection

  • Think about your most recent interactions with Claude Code. Which instructions did you find yourself repeating? How might a skill have saved you time?
  • Consider your team's workflow. Which standards or processes would benefit most from being encoded as skills?

What's next

In the next lesson, you'll create your first skill from scratch and learn how Claude Code discovers, matches, and loads skills behind the scenes.